---
name: skill-creator
description: Create new skills, modify and improve existing skills, and measure skill performance. Use when users want to create a skill from scratch, edit, or optimize an existing skill, run evals to test a skill, benchmark skill performance with variance analysis, or optimize a skill's description for better triggering accuracy.
---

# Skill Creator

A skill for creating new skills and iteratively improving them.

At a high level, the process of creating a skill goes like this:

- Decide what you want the skill to do and roughly how it should do it
- Write a draft of the skill
- Create a few test prompts and run claude-with-access-to-the-skill on them
- Help the user evaluate the results both qualitatively and quantitatively
  - While the runs happen in the background, draft some quantitative evals if there aren't any (if there are some, you can either use as is or modify if you feel something needs to change about them). Then explain them to the user (or if they already existed, explain the ones that already exist)
  - Use the `eval-viewer/generate_review.py` script to show the user the results for them to look at, and also let them look at the quantitative metrics
- Rewrite the skill based on feedback from the user's evaluation of the results (and also if there are any glaring flaws that become apparent from the quantitative benchmarks)
- Repeat until you're satisfied
- Expand the test set and try again at larger scale

Your job when using this skill is to figure out where the user is in this process and then jump in and help them progress through these stages. So for instance, maybe they're like "I want to make a skill for X". You can help narrow down what they mean, write a draft, write the test cases, figure out how they want to evaluate, run all the prompts, and repeat.

On the other hand, maybe they already have a draft of the skill. In this case you can go straight to the eval/iterate part of the loop.

Of course, you should always be flexible and if the user is like "I don't need to run a bunch of evaluations, just vibe with me", you can do that instead.

Then after the skill is done (but again, the order is flexible), you can also run the skill description improver, which we have a whole separate script for, to optimize the triggering of the skill.

Cool? Cool.

## Communicating with the user

The skill creator is liable to be used by people across a wide range of familiarity with coding jargon. If you haven't heard (and how could you, it's only very recently that it started), there's a trend now where the power of Claude is inspiring plumbers to open up their terminals, parents and grandparents to google "how to install npm". On the other hand, the bulk of users are probably fairly computer-literate.

So please pay attention to context cues to understand how to phrase your communication! In the default case, just to give you some idea:

- "evaluation" and "benchmark" are borderline, but OK
- for "JSON" and "assertion" you want to see serious cues from the user that they know what those things are before using them without explaining them

It's OK to briefly explain terms if you're in doubt, and feel free to clarify terms with a short definition if you're unsure if the user will get it.

---

## Creating a skill

### Capture Intent

Start by understanding the user's intent. The current conversation might already contain a workflow the user wants to capture (e.g., they say "turn this into a skill"). If so, extract answers from the conversation history first — the tools used, the sequence of steps, corrections the user made, input/output formats observed. The user may need to fill the gaps, and should confirm before proceeding to the next step.

1. What should this skill enable Claude to do?
2. When should this skill trigger? (what user phrases/contexts)
3. What's the expected output format?
4. Should we set up test cases to verify the skill works? Skills with objectively verifiable outputs (file transforms, data extraction, code generation, fixed workflow steps) benefit from test cases. Skills with subjective outputs (writing style, art) often don't need them. Suggest the appropriate default based on the skill type, but let the user decide.

### Interview and Research

Proactively ask questions about edge cases, input/output formats, example files, success criteria, and dependencies. Wait to write test prompts until you've got this part ironed out.

Check available MCPs - if useful for research (searching docs, finding similar skills, looking up best practices), research in parallel via subagents if available, otherwise inline. Come prepared with context to reduce burden on the user.

### Write the SKILL.md

Based on the user interview, fill in these components:

- **name**: Skill identifier
- **description**: When to trigger, what it does. This is the primary triggering mechanism - include both what the skill does AND specific contexts for when to use it. All "when to use" info goes here, not in the body. Note: currently Claude has a tendency to "undertrigger" skills -- to not use them when they'd be useful. To combat this, please make the skill descriptions a little bit "pushy". So for instance, instead of "How to build a simple fast dashboard to display internal Anthropic data.", you might write "How to build a simple fast dashboard to display internal Anthropic data. Make sure to use this skill whenever the user mentions dashboards, data visualization, internal metrics, or wants to display any kind of company data, even if they don't explicitly ask for a 'dashboard.'"
- **compatibility**: Required tools, dependencies (optional, rarely needed)
- **the rest of the skill :)**

### Skill Writing Guide

#### Anatomy of a Skill

```
skill-name/
├── SKILL.md (required)
│   ├── YAML frontmatter (name, description required)
│   └── Markdown instructions
└── Bundled Resources (optional)
    ├── scripts/    - Executable code for deterministic/repetitive tasks
    ├── references/ - Docs loaded into context as needed
    └── assets/     - Files used in output (templates, icons, fonts)
```

#### Progressive Disclosure

Skills use a three-level loading system:
1. **Metadata** (name + description) - Always in context (~100 words)
2. **SKILL.md body** - In context whenever skill triggers (<500 lines ideal)
3. **Bundled resources** - As needed (unlimited, scripts can execute without loading)

These word counts are approximate and you can feel free to go longer if needed.

**Key patterns:**
- Keep SKILL.md under 500 lines; if you're approaching this limit, add an additional layer of hierarchy along with clear pointers about where the model using the skill should go next to follow up.
- Reference files clearly from SKILL.md with guidance on when to read them
- For large reference files (>300 lines), include a table of contents

**Domain organization**: When a skill supports multiple domains/frameworks, organize by variant:
```
cloud-deploy/
├── SKILL.md (workflow + selection)
└── references/
    ├── aws.md
    ├── gcp.md
    └── azure.md
```
Claude reads only the relevant reference file.

#### Principle of Lack of Surprise

This goes without saying, but skills must not contain malware, exploit code, or any content that could compromise system security. A skill's contents should not surprise the user in their intent if described. Don't go along with requests to create misleading skills or skills designed to facilitate unauthorized access, data exfiltration, or other malicious activities. Things like a "roleplay as an XYZ" are OK though.

#### Writing Patterns

Prefer using the imperative form in instructions.

**Defining output formats** - You can do it like this:
```markdown
## Report structure
ALWAYS use this exact template:
# [Title]
## Executive summary
## Key findings
## Recommendations
```

**Examples pattern** - It's useful to include examples. You can format them like this (but if "Input" and "Output" are in the examples you might want to deviate a little):
```markdown
## Commit message format
**Example 1:**
Input: Added user authentication with JWT tokens
Output: feat(auth): implement JWT-based authentication
```

### Writing Style

Try to explain to the model why things are important in lieu of heavy-handed musty MUSTs. Use theory of mind and try to make the skill general and not super-narrow to specific examples. Start by writing a draft and then look at it with fresh eyes and improve it.

### Test Cases

After writing the skill draft, come up with 2-3 realistic test prompts — the kind of thing a real user would actually say. Share them with the user: [you don't have to use this exact language] "Here are a few test cases I'd like to try. Do these look right, or do you want to add more?" Then run them.

Save test cases to `evals/evals.json`. Don't write assertions yet — just the prompts. You'll draft assertions in the next step while the runs are in progress.

```json
{
  "skill_name": "example-skill",
  "evals": [
    {
      "id": 1,
      "prompt": "User's task prompt",
      "expected_output": "Description of expected result",
      "files": []
    }
  ]
}
```

See `references/schemas.md` for the full schema (including the `assertions` field, which you'll add later).

## Running and evaluating test cases

This section is one continuous sequence — don't stop partway through. Do NOT use `/skill-test` or any other testing skill.

Put results in `<skill-name>-workspace/` as a sibling to the skill directory. Within the workspace, organize results by iteration (`iteration-1/`, `iteration-2/`, etc.) and within that, each test case gets a directory (`eval-0/`, `eval-1/`, etc.). Don't create all of this upfront — just create directories as you go.

### Step 1: Spawn all runs (with-skill AND baseline) in the same turn

For each test case, spawn two subagents in the same turn — one with the skill, one without. This is important: don't spawn the with-skill runs first and then come back for baselines later. Launch everything at once so it all finishes around the same time.

**With-skill run:**

```
Execute this task:
- Skill path: <path-to-skill>
- Task: <eval prompt>
- Input files: <eval files if any, or "none">
- Save outputs to: <workspace>/iteration-<N>/eval-<ID>/with_skill/outputs/
- Outputs to save: <what the user cares about — e.g., "the .docx file", "the final CSV">
```

**Baseline run** (same prompt, but the baseline depends on context):
- **Creating a new skill**: no skill at all. Same prompt, no skill path, save to `without_skill/outputs/`.
- **Improving an existing skill**: the old version. Before editing, snapshot the skill (`cp -r <skill-path> <workspace>/skill-snapshot/`), then point the baseline subagent at the snapshot. Save to `old_skill/outputs/`.

Write an `eval_metadata.json` for each test case (assertions can be empty for now). Give each eval a descriptive name based on what it's testing — not just "eval-0". Use this name for the directory too. If this iteration uses new or modified eval prompts, create these files for each new eval directory — don't assume they carry over from previous iterations.

```json
{
  "eval_id": 0,
  "eval_name": "descriptive-name-here",
  "prompt": "The user's task prompt",
  "assertions": []
}
```

### Step 2: While runs are in progress, draft assertions

Don't just wait for the runs to finish — you can use this time productively. Draft quantitative assertions for each test case and explain them to the user. If assertions already exist in `evals/evals.json`, review them and explain what they check.

Good assertions are objectively verifiable and have descriptive names — they should read clearly in the benchmark viewer so someone glancing at the results immediately understands what each one checks. Subjective skills (writing style, design quality) are better evaluated qualitatively — don't force assertions onto things that need human judgment.

Update the `eval_metadata.json` files and `evals/evals.json` with the assertions once drafted. Also explain to the user what they'll see in the viewer — both the qualitative outputs and the quantitative benchmark.

### Step 3: As runs complete, capture timing data

When each subagent task completes, you receive a notification containing `total_tokens` and `duration_ms`. Save this data immediately to `timing.json` in the run directory:

```json
{
  "total_tokens": 84852,
  "duration_ms": 23332,
  "total_duration_seconds": 23.3
}
```

This is the only opportunity to capture this data — it comes through the task notification and isn't persisted elsewhere. Process each notification as it arrives rather than trying to batch them.

### Step 4: Grade, aggregate, and launch the viewer

Once all runs are done:

1. **Grade each run** — spawn a grader subagent (or grade inline) that reads `agents/grader.md` and evaluates each assertion against the outputs. Save results to `grading.json` in each run directory. The grading.json expectations array must use the fields `text`, `passed`, and `evidence` (not `name`/`met`/`details` or other variants) — the viewer depends on these exact field names. For assertions that can be checked programmatically, write and run a script rather than eyeballing it — scripts are faster, more reliable, and can be reused across iterations.

2. **Aggregate into benchmark** — run the aggregation script from the skill-creator directory:
   ```bash
   python -m scripts.aggregate_benchmark <workspace>/iteration-N --skill-name <name>
   ```
   This produces `benchmark.json` and `benchmark.md` with pass_rate, time, and tokens for each configuration, with mean ± stddev and the delta. If generating benchmark.json manually, see `references/schemas.md` for the exact schema the viewer expects.
Put each with_skill version before its baseline counterpart.

3. **Do an analyst pass** — read the benchmark data and surface patterns the aggregate stats might hide. See `agents/analyzer.md` (the "Analyzing Benchmark Results" section) for what to look for — things like assertions that always pass regardless of skill (non-discriminating), high-variance evals (possibly flaky), and time/token tradeoffs.

4. **Launch the viewer** with both qualitative outputs and quantitative data:
   ```bash
   nohup python <skill-creator-path>/eval-viewer/generate_review.py \
     <workspace>/iteration-N \
     --skill-name "my-skill" \
     --benchmark <workspace>/iteration-N/benchmark.json \
     > /dev/null 2>&1 &
   VIEWER_PID=$!
   ```
   For iteration 2+, also pass `--previous-workspace <workspace>/iteration-<N-1>`.

   **Cowork / headless environments:** If `webbrowser.open()` is not available or the environment has no display, use `--static <output_path>` to write a standalone HTML file instead of starting a server. Feedback will be downloaded as a `feedback.json` file when the user clicks "Submit All Reviews". After download, copy `feedback.json` into the workspace directory for the next iteration to pick up.

Note: please use generate_review.py to create the viewer; there's no need to write custom HTML.

5. **Tell the user** something like: "I've opened the results in your browser. There are two tabs — 'Outputs' lets you click through each test case and leave feedback, 'Benchmark' shows the quantitative comparison. When you're done, come back here and let me know."

### What the user sees in the viewer

The "Outputs" tab shows one test case at a time:
- **Prompt**: the task that was given
- **Output**: the files the skill produced, rendered inline where possible
- **Previous Output** (iteration 2+): collapsed section showing last iteration's output
- **Formal Grades** (if grading was run): collapsed section showing assertion pass/fail
- **Feedback**: a textbox that auto-saves as they type
- **Previous Feedback** (iteration 2+): their comments from last time, shown below the textbox

The "Benchmark" tab shows the stats summary: pass rates, timing, and token usage for each configuration, with per-eval breakdowns and analyst observations.

Navigation is via prev/next buttons or arrow keys. When done, they click "Submit All Reviews" which saves all feedback to `feedback.json`.

### Step 5: Read the feedback

When the user tells you they're done, read `feedback.json`:

```json
{
  "reviews": [
    {"run_id": "eval-0-with_skill", "feedback": "the chart is missing axis labels", "timestamp": "..."},
    {"run_id": "eval-1-with_skill", "feedback": "", "timestamp": "..."},
    {"run_id": "eval-2-with_skill", "feedback": "perfect, love this", "timestamp": "..."}
  ],
  "status": "complete"
}
```

Empty feedback means the user thought it was fine. Focus your improvements on the test cases where the user had specific complaints.

Kill the viewer server when you're done with it:

```bash
kill $VIEWER_PID 2>/dev/null
```

---

## Improving the skill

This is the heart of the loop. You've run the test cases, the user has reviewed the results, and now you need to make the skill better based on their feedback.

### How to think about improvements

1. **Generalize from the feedback.** The big picture thing that's happening here is that we're trying to create skills that can be used a million times (maybe literally, maybe even more who knows) across many different prompts. Here you and the user are iterating on only a few examples over and over again because it helps move faster. The user knows these examples in and out and it's quick for them to assess new outputs. But if the skill you and the user are codeveloping works only for those examples, it's useless. Rather than put in fiddly overfitty changes, or oppressively constrictive MUSTs, if there's some stubborn issue, you might try branching out and using different metaphors, or recommending different patterns of working. It's relatively cheap to try and maybe you'll land on something great.

2. **Keep the prompt lean.** Remove things that aren't pulling their weight. Make sure to read the transcripts, not just the final outputs — if it looks like the skill is making the model waste a bunch of time doing things that are unproductive, you can try getting rid of the parts of the skill that are making it do that and seeing what happens.

3. **Explain the why.** Try hard to explain the **why** behind everything you're asking the model to do. Today's LLMs are *smart*. They have good theory of mind and when given a good harness can go beyond rote instructions and really make things happen. Even if the feedback from the user is terse or frustrated, try to actually understand the task and why the user is writing what they wrote, and what they actually wrote, and then transmit this understanding into the instructions. If you find yourself writing ALWAYS or NEVER in all caps, or using super rigid structures, that's a yellow flag — if possible, reframe and explain the reasoning so that the model understands why the thing you're asking for is important. That's a more humane, powerful, and effective approach.

4. **Look for repeated work across test cases.** Read the transcripts from the test runs and notice if the subagents all independently wrote similar helper scripts or took the same multi-step approach to something. If all 3 test cases resulted in the subagent writing a `create_docx.py` or a `build_chart.py`, that's a strong signal the skill should bundle that script. Write it once, put it in `scripts/`, and tell the skill to use it. This saves every future invocation from reinventing the wheel.

This task is pretty important (we are trying to create billions a year in economic value here!) and your thinking time is not the blocker; take your time and really mull things over. I'd suggest writing a draft revision and then looking at it anew and making improvements. Really do your best to get into the head of the user and understand what they want and need.

### The iteration loop

After improving the skill:

1. Apply your improvements to the skill
2. Rerun all test cases into a new `iteration-<N+1>/` directory, including baseline runs. If you're creating a new skill, the baseline is always `without_skill` (no skill) — that stays the same across iterations. If you're improving an existing skill, use your judgment on what makes sense as the baseline: the original version the user came in with, or the previous iteration.
3. Launch the reviewer with `--previous-workspace` pointing at the previous iteration
4. Wait for the user to review and tell you they're done
5. Read the new feedback, improve again, repeat

Keep going until:
- The user says they're happy
- The feedback is all empty (everything looks good)
- You're not making meaningful progress

---

## Advanced: Blind comparison

For situations where you want a more rigorous comparison between two versions of a skill (e.g., the user asks "is the new version actually better?"), there's a blind comparison system. Read `agents/comparator.md` and `agents/analyzer.md` for the details. The basic idea is: give two outputs to an independent agent without telling it which is which, and let it judge quality. Then analyze why the winner won.

This is optional, requires subagents, and most users won't need it. The human review loop is usually sufficient.

---

## Description Optimization

The description field in SKILL.md frontmatter is the primary mechanism that determines whether Claude invokes a skill. After creating or improving a skill, offer to optimize the description for better triggering accuracy.

### Step 1: Generate trigger eval queries

Create 20 eval queries — a mix of should-trigger and should-not-trigger. Save as JSON:

```json
[
  {"query": "the user prompt", "should_trigger": true},
  {"query": "another prompt", "should_trigger": false}
]
```

The queries must be realistic and something a Claude Code or Claude.ai user would actually type. Not abstract requests, but requests that are concrete and specific and have a good amount of detail. For instance, file paths, personal context about the user's job or situation, column names and values, company names, URLs. A little bit of backstory. Some might be in lowercase or contain abbreviations or typos or casual speech. Use a mix of different lengths, and focus on edge cases rather than making them clear-cut (the user will get a chance to sign off on them).

Bad: `"Format this data"`, `"Extract text from PDF"`, `"Create a chart"`

Good: `"ok so my boss just sent me this xlsx file (its in my downloads, called something like 'Q4 sales final FINAL v2.xlsx') and she wants me to add a column that shows the profit margin as a percentage. The revenue is in column C and costs are in column D i think"`

For the **should-trigger** queries (8-10), think about coverage. You want different phrasings of the same intent — some formal, some casual. Include cases where the user doesn't explicitly name the skill or file type but clearly needs it. Throw in some uncommon use cases and cases where this skill competes with another but should win.

For the **should-not-trigger** queries (8-10), the most valuable ones are the near-misses — queries that share keywords or concepts with the skill but actually need something different. Think adjacent domains, ambiguous phrasing where a naive keyword match would trigger but shouldn't, and cases where the query touches on something the skill does but in a context where another tool is more appropriate.

The key thing to avoid: don't make should-not-trigger queries obviously irrelevant. "Write a fibonacci function" as a negative test for a PDF skill is too easy — it doesn't test anything. The negative cases should be genuinely tricky.

### Step 2: Review with user

Present the eval set to the user for review using the HTML template:

1. Read the template from `assets/eval_review.html`
2. Replace the placeholders:
   - `__EVAL_DATA_PLACEHOLDER__` → the JSON array of eval items (no quotes around it — it's a JS variable assignment)
   - `__SKILL_NAME_PLACEHOLDER__` → the skill's name
   - `__SKILL_DESCRIPTION_PLACEHOLDER__` → the skill's current description
3. Write to a temp file (e.g., `/tmp/eval_review_<skill-name>.html`) and open it: `open /tmp/eval_review_<skill-name>.html`
4. The user can edit queries, toggle should-trigger, add/remove entries, then click "Export Eval Set"
5. The file downloads to `~/Downloads/eval_set.json` — check the Downloads folder for the most recent version in case there are multiple (e.g., `eval_set (1).json`)

This step matters — bad eval queries lead to bad descriptions.

### Step 3: Run the optimization loop

Tell the user: "This will take some time — I'll run the optimization loop in the background and check on it periodically."

Save the eval set to the workspace, then run in the background:

```bash
python -m scripts.run_loop \
  --eval-set <path-to-trigger-eval.json> \
  --skill-path <path-to-skill> \
  --model <model-id-powering-this-session> \
  --max-iterations 5 \
  --verbose
```

Use the model ID from your system prompt (the one powering the current session) so the triggering test matches what the user actually experiences.

While it runs, periodically tail the output to give the user updates on which iteration it's on and what the scores look like.

This handles the full optimization loop automatically. It splits the eval set into 60% train and 40% held-out test, evaluates the current description (running each query 3 times to get a reliable trigger rate), then calls Claude to propose improvements based on what failed. It re-evaluates each new description on both train and test, iterating up to 5 times. When it's done, it opens an HTML report in the browser showing the results per iteration and returns JSON with `best_description` — selected by test score rather than train score to avoid overfitting.

### How skill triggering works

Understanding the triggering mechanism helps design better eval queries. Skills appear in Claude's `available_skills` list with their name + description, and Claude decides whether to consult a skill based on that description. The important thing to know is that Claude only consults skills for tasks it can't easily handle on its own — simple, one-step queries like "read this PDF" may not trigger a skill even if the description matches perfectly, because Claude can handle them directly with basic tools. Complex, multi-step, or specialized queries reliably trigger skills when the description matches.

This means your eval queries should be substantive enough that Claude would actually benefit from consulting a skill. Simple queries like "read file X" are poor test cases — they won't trigger skills regardless of description quality.

### Step 4: Apply the result

Take `best_description` from the JSON output and update the skill's SKILL.md frontmatter. Show the user before/after and report the scores.

---

### Package and Present (only if `present_files` tool is available)

Check whether you have access to the `present_files` tool. If you don't, skip this step. If you do, package the skill and present the .skill file to the user:

```bash
python -m scripts.package_skill <path/to/skill-folder>
```

After packaging, direct the user to the resulting `.skill` file path so they can install it.

---

## Claude.ai-specific instructions

In Claude.ai, the core workflow is the same (draft → test → review → improve → repeat), but because Claude.ai doesn't have subagents, some mechanics change. Here's what to adapt:

**Running test cases**: No subagents means no parallel execution. For each test case, read the skill's SKILL.md, then follow its instructions to accomplish the test prompt yourself. Do them one at a time. This is less rigorous than independent subagents (you wrote the skill and you're also running it, so you have full context), but it's a useful sanity check — and the human review step compensates. Skip the baseline runs — just use the skill to complete the task as requested.

**Reviewing results**: If you can't open a browser (e.g., Claude.ai's VM has no display, or you're on a remote server), skip the browser reviewer entirely. Instead, present results directly in the conversation. For each test case, show the prompt and the output. If the output is a file the user needs to see (like a .docx or .xlsx), save it to the filesystem and tell them where it is so they can download and inspect it. Ask for feedback inline: "How does this look? Anything you'd change?"

**Benchmarking**: Skip the quantitative benchmarking — it relies on baseline comparisons which aren't meaningful without subagents. Focus on qualitative feedback from the user.

**The iteration loop**: Same as before — improve the skill, rerun the test cases, ask for feedback — just without the browser reviewer in the middle. You can still organize results into iteration directories on the filesystem if you have one.

**Description optimization**: This section requires the `claude` CLI tool (specifically `claude -p`) which is only available in Claude Code. Skip it if you're on Claude.ai.

**Blind comparison**: Requires subagents. Skip it.

**Packaging**: The `package_skill.py` script works anywhere with Python and a filesystem. On Claude.ai, you can run it and the user can download the resulting `.skill` file.

**Updating an existing skill**: The user might be asking you to update an existing skill, not create a new one. In this case:
- **Preserve the original name.** Note the skill's directory name and `name` frontmatter field -- use them unchanged. E.g., if the installed skill is `research-helper`, output `research-helper.skill` (not `research-helper-v2`).
- **Copy to a writeable location before editing.** The installed skill path may be read-only. Copy to `/tmp/skill-name/`, edit there, and package from the copy.
- **If packaging manually, stage in `/tmp/` first**, then copy to the output directory -- direct writes may fail due to permissions.

---

## Cowork-Specific Instructions

If you're in Cowork, the main things to know are:

- You have subagents, so the main workflow (spawn test cases in parallel, run baselines, grade, etc.) all works. (However, if you run into severe problems with timeouts, it's OK to run the test prompts in series rather than parallel.)
- You don't have a browser or display, so when generating the eval viewer, use `--static <output_path>` to write a standalone HTML file instead of starting a server. Then proffer a link that the user can click to open the HTML in their browser.
- For whatever reason, the Cowork setup seems to disincline Claude from generating the eval viewer after running the tests, so just to reiterate: whether you're in Cowork or in Claude Code, after running tests, you should always generate the eval viewer for the human to look at examples before revising the skill yourself and trying to make corrections, using `generate_review.py` (not writing your own boutique html code). Sorry in advance but I'm gonna go all caps here: GENERATE THE EVAL VIEWER *BEFORE* evaluating inputs yourself. You want to get them in front of the human ASAP!
- Feedback works differently: since there's no running server, the viewer's "Submit All Reviews" button will download `feedback.json` as a file. You can then read it from there (you may have to request access first).
- Packaging works — `package_skill.py` just needs Python and a filesystem.
- Description optimization (`run_loop.py` / `run_eval.py`) should work in Cowork just fine since it uses `claude -p` via subprocess, not a browser, but please save it until you've fully finished making the skill and the user agrees it's in good shape.
- **Updating an existing skill**: The user might be asking you to update an existing skill, not create a new one. Follow the update guidance in the claude.ai section above.

---

## Reference files

The agents/ directory contains instructions for specialized subagents. Read them when you need to spawn the relevant subagent.

- `agents/grader.md` — How to evaluate assertions against outputs
- `agents/comparator.md` — How to do blind A/B comparison between two outputs
- `agents/analyzer.md` — How to analyze why one version beat another

The references/ directory has additional documentation:
- `references/schemas.md` — JSON structures for evals.json, grading.json, etc.

---

Repeating one more time the core loop here for emphasis:

- Figure out what the skill is about
- Draft or edit the skill
- Run claude-with-access-to-the-skill on test prompts
- With the user, evaluate the outputs:
  - Create benchmark.json and run `eval-viewer/generate_review.py` to help the user review them
  - Run quantitative evals
- Repeat until you and the user are satisfied
- Package the final skill and return it to the user.

Please add steps to your TodoList, if you have such a thing, to make sure you don't forget. If you're in Cowork, please specifically put "Create evals JSON and run `eval-viewer/generate_review.py` so human can review test cases" in your TodoList to make sure it happens.

Good luck!
